Loading
In this lessonBy the end, you’ll be able to
  • Name the five decisions of a Claude Enterprise rollout
  • Write your rollout objective: what success looks like, and any constraints
  • Start your work-along companion, the decision record that becomes your rollout plan

If you’re here, you’re leading or assisting with the rollout of Claude Enterprise at your company. This course is written for that person: the admin, specifically the Owner, since the five decisions ahead are organization-wide settings that take Owner-level access. Every “you” in these lessons assumes you are in that seat. This course walks you through the five decisions that form the foundation of every company’s Claude rollout. The aim is to assemble the rollout plan as you go along.

Rolling out Claude Enterprise across your company is much more than just putting a tool behind single sign-on. Done well, this rollout can transform how your teams work, and the decisions in this course will help you do so according to your company’s unique objectives.

One note on scope: this course focuses on judgment, not mechanics. For step-by-step setup, each lesson links out to help center articles. For questions about your own setup, ask your account advisor, the AI assistant in your organization settings, if your organization has it.

The five decisions

Every enterprise rollout answers the same five questions:

  • Structure & Identity (Lessons 4 and 5): How many organizations do you run, and which groups live inside them? Every other control scopes to the groups you define here.
  • Access (Lessons 6 and 7): Which surfaces (the places members use Claude) and connectors does each group get? That reach depends on the groups existing.
  • Governance (Lesson 8): Who can build and share customizations, and how freely? The answer depends on what access already reaches.
  • Spend (Lessons 9 and 10): Where do caps sit, and who owns the escalation? Caps attach to groups and get tuned once usage appears.
  • Visibility (Lessons 11 and 12): What can you measure, and how long is data kept? Visibility is how you measure the outcomes of the other four decisions.

These decisions should be made in this order because each decision scopes the ones after it.

Four settings that are hard to undo

Four settings require a bit of extra care to help your rollout go smoothly:

  • Domain claiming (Lesson 3): this setting brings the personal accounts on your email domain into your organization; once on, it can’t be reversed.
  • Organization topology (how many organizations you run) (Lesson 4): merging or splitting organizations later means re-provisioning every affected member.
  • Group structure (Lesson 5): most of your controls attach to groups; changing a live IdP-group-to-role mapping shifts access for every member it covers.
  • Data retention (Lesson 11): you can change the retention period whenever you like, but conversations already deleted under a shorter window are gone for good.

The interactive widget below maps the five decisions and flags where these four settings live. You’ll review this map in Lesson 13, once all five decisions are made, to see what changing any one of them sets off.

Loading

The frame you will use for every decision

Every lesson that sets a configuration decision (Lessons 4 to 11) follows the same three steps, under the same three headings, in this order:

1 · Your decision: what you are deciding, stated in a sentence or two.

2 · The choices you can make: the options in front of you, laid out plainly, and what points you toward one over another.

3 · If you change this later: what to consider before you reverse the decision, for you as the admin and for your members. Every decision carries this slot; where a change is cheap, it says so in a sentence.

Your rollout objective

Instead of starting with settings, the first move is to determine what your company is truly trying to achieve with Claude Enterprise. For many companies the answer is broad transformation: a new way of working, everywhere. For others the mandate is narrower, such as enablement for a specific team, a specific workflow, or a commitment leadership has already made. Whatever the answer, the same five decisions apply. Your objective shapes how you make them.

A useful rollout objective has two halves. The first half is what success looks like. The second is any constraints that are particular to your company or its teams. Whatever the size of your company, you should identify a single company-wide ambition. Be specific — what does it look like and how will you communicate this vision to your employees? Unit-level nuance enters later, through rollout phasing and the audiences you measure for, not through per-unit goals. You’ll start the course with this objective, and then add to it as you get more insights.

Pluto: the example you will follow

Pluto is a fictional example company that will run throughout the course as a way to illustrate the types of decisions you’ll need to make as you deploy Claude Enterprise. Pluto runs five business units: Retail, B2B, Payments & Trust, Platform, and Ops. Payments & Trust operates under financial regulation. It has both ordinary teams and a regulated one, so you can see how those constraints inform decision-making.

Pluto’s rollout objective is for every one of Pluto’s five business units to use Claude in its daily work by the end of the quarter, measured as weekly active usage in each unit, without a single security escalation from Payments & Trust. The first half is the company-wide ambition, specific and tangible. The second is the constraint that must hold. When a choice would get Pluto to broad adoption faster but risks that escalation, Pluto takes the slower path. In every decision-focused lesson, you will learn the concept, see how Pluto applied it, and then apply it to your own company in the activity.

Your companion

The work-along companion is the document you fill in as you work through this course. It is a rollout plan with one section per lesson, grouped under the same five decisions: each lesson ends with you recording either your decision or the context you will take to its owner. It is a record you can walk your stakeholders through at kickoff, and the one you come back to as the rollout moves. Download the work-along companion now and fill it in as you go.

Lesson activity

Determine your company’s rollout objective now, including the company-wide ambition you’re after and the constraint that must hold on the way there. You’ll enter it in the intake questionnaire in the next lesson, and hold every one of the five decisions against it.

→ Record this in the work-along companion, section Lesson 1.

Downloads

  • Work-along companion (Word)

    The editable Word version of the rollout plan you fill in lesson by lesson.

    Download
  • Work-along companion (PDF)

    The same rollout plan as a fillable PDF.

    Download

What’s next

Before you make any of the five decisions, you need to know who owns each one. In the next lesson, you’ll name an owner for every decision, and run the intake questionnaire that surfaces the calls you will bring to a stakeholder.