This is the third of the five decisions, Governance. You’ve decided what Claude can reach. Now you’ll learn about the customizations that change how Claude works, and how those changes can cascade across your organization. Skills, shared setups, and the always-on guidance your organization gives Claude all sit here because they answer one question at different layers: how much of what one member sets up can reach others?
User customizations and organization instructions
This lesson focuses on three types of customizations. The sections below unpack each one, then take up the posture (your organization’s rule for who may create, share, and scale them) that governs how far they spread.
-
Skills and plugins
A skill(opens in new tab) is a folder of instructions, scripts, and resources that Claude loads when a task calls for it. In practice it packages a workflow so Claude runs it the same way every time: a first-pass contract reviewer your legal team runs against its own playbook, a summary formatter that writes in your voice, or an incident postmortem in your template. With a skill, Claude already knows your conventions, so nobody re-explains them in every conversation.
A plugin(opens in new tab) bundles skills with other components (connectors, sub-agents) so a whole toolkit installs at once; the same posture covers skills and plugins, so the rest of this lesson says “customizations” for the family. A plugin can’t give a member a connector or capability their groups don’t include; it works with what’s already there.
-
Projects
A project(opens in new tab) is a workspace with its own context and files, which persist for everyone working in it. Projects sharing decides whether a project one member builds can be shared with others in your organization, and how widely. Turning “Public projects” off makes every public project private, so anyone who wasn’t added to one loses access. No one can make a new one public, though sharing with named people or groups continues. Sharing a project with a group is in beta, so the granularity you see may differ from another organization’s; the setting itself is the posture choice.
-
Organization instructions
Organization instructions(opens in new tab) are a block of guidance included in your members’ conversations with Claude on the surfaces that support it: your organization’s always-on context. Use it to give Claude standing facts and standing instructions: who your organization is and how it’s structured, the tone for customer-facing writing, or a rule for every session, such as citing the source document whenever Claude quotes internal material. Pluto’s version appears later in this lesson.
Why customizations need governance
The ability to share customization adds real value to members’ experience of working with Claude. A skill one member builds can codify a workflow a team already runs, so it spreads in a form that is more uniform and often faster and higher quality. Members can also build workflows that didn’t exist before Claude and scale those across your organization.
The flip side is sprawl: left ungoverned, your organization could end up with tens of near-duplicate skills, untested workflows spreading to teams that assume they were reviewed, or sensitive data made accessible by sharing a project organization-wide. Governance is how you keep the spread deliberate, and deciding who you allow to make and scale customizations is the heart of it.
Governance comes down to three questions:
- What customizations are allowed to do when they run?
- Who can create them, and who can use them?
- How do they move from the member who built them to everyone else?
What customizations can do when they run
What a skill is allowed to do when it runs depends on capabilities: some skills run code, some search the web, some read files. A skill only runs when the capability it needs is on, so when you enable a capability, check both toggles together: the capability and the skills your teams will rely on that need it. Skills require code execution: in Organization settings you turn on the Cloud code execution and file creation setting (some consoles still show it as Code execution and file creation) as well as Skills before members can use a skill at all. Leave a capability a skill depends on switched off organization-wide and the skill your finance team wants (say, a research summarizer) won’t be available at all.
Who can create and use them
Whether members can create and use skills is an organization-wide setting. It’s one of the handful of settings that sit above your groups rather than attaching to one, though a custom role’s Create skills capability decides who can build, and its sharing capabilities decide who can share. Distribution can attach to a group, though: a skill bundled into a plugin can be assigned to a specific group, so only that group sees it.
How they move to everyone else
How a skill spreads is governed by four separate distribution controls, which make up your posture:
- Owner provisioning: an Owner uploads a skill and it reaches every member’s skills list, enabled by default (members can toggle it off for themselves). Only Owners, and anyone whose role has Libraries set to “Can manage”, can add or remove these.
- Skill sharing (on by default unless your organization has set a skills preference): members share a skill, or a plugin they made, directly with specific colleagues, who can use it but not edit it.
- Share with groups (off by default): members share a skill or plugin with an entire group that has “Share resources with this group” on.
- Publishing (“Off”, “Requires review”, or “Open”): members submit a skill or plugin to the organization library, where it can reach the whole organization (at review, the approver chooses whether everyone or specific groups get it). With “Off”, members can’t submit, though Owners can still add skills for the whole organization directly. With “Requires review”, each submission and each later version waits for an Owner, or anyone whose role has Libraries set to “Can manage”, to approve it; no one can approve their own. With “Open”, submissions can publish without review. If no one in your organization has chosen a Publishing value, a default applies, and it isn’t the same for every organization, so check which one you have.
Pluto’s governance
Pluto runs a split posture: members in most groups build freely and share within their group, and anything headed beyond the group goes through a named reviewer in that group; Payments & Trust runs tighter, so nothing built there is shared at all until it’s approved (approve-first), a rule Pluto enforces through its reviewer and its policy; a custom role can also switch off skill sharing and project sharing for one group’s members, if you want the product to hold part of a rule like this. Pluto’s organization instructions name Pluto, its five business units, and its house style for customer-facing writing. They read: “You are assisting Pluto, a fintech with five business units: Retail, B2B, Payments & Trust, Platform, and Ops. Customer-facing writing is plain and short, in Pluto’s house style.”
The interactive widget below follows one skill through the build-review-publish loop: switch between the postures — Pluto’s open build with reviewed spread for most groups, approve-first for Payments & Trust — and watch where the review gate sits.
1 · Your decision
Your customization posture: how freely do members create and share skills, plugins, and projects, and does one posture cover the whole organization?
2 · The choices you can make
There isn’t a single posture most companies share here; the posture tracks how your company already handles the tools its own people build. Three postures cover most cases:
| The choice | When you’d choose it | What it means and the impact it has |
|---|---|---|
| Open build, reviewed spread | You want members to experiment and build freely, and you have a CoE or champions group that can vet what spreads beyond the builder. | Anyone can build customizations for themselves, but promoting one to the whole organization goes through a review first. Members keep experimenting freely, and with Publishing set to Requires review, nothing a member submits reaches the organization library until a reviewer approves it. Settings: Skill sharing on, Publishing set to Requires review. |
| Centralized | A staffed central team already owns how the tools your people build get made and scaled, and you want Claude customizations to run through it. | A staffed team builds and vets everything; members install from what is published to the organization. Everything in use meets your standards; the trade is slower spread. Settings: Skill sharing off, Publishing set to Off; Owner provisioning only. |
| Fully open | A small or high-trust organization where members would sanity-check each other’s work anyway and formal review would only slow them down. | Anyone builds, shares, and installs; vetting is social rather than procedural. Nothing gates the spread. Settings: all sharing on, Publishing set to Open. |
3 · If you change this later
Most posture settings are freely reversible: change one and it applies from that point, with no undo work. The two directions aren’t equal, though. Loosening is free — allow more building and sharing, and members gain room. Tightening is the direction to be deliberate about, and two settings behave in opposite ways. Turning off “Public projects” reaches what is already there: public projects become private, and they stay private if you turn it back on. A stricter Publishing setting doesn’t remove anything already published, which stays in the organization library until an Owner removes it, so review the skills in heavy use against the new rule and remove any that don’t meet it. Removing a skill from the library can’t be undone: it permanently deletes the skill and all of its versions for everyone, and people who have it turned on lose it right away.
Set up resources
When you’ve made the call, the create-and-share settings, code execution, projects sharing, and organization instructions live in Organization settings.
- What are skills?(opens in new tab): what a skill is and does from the member side, before you set the posture that governs them.
- Provision and manage skills for your organization(opens in new tab): creating, enabling, and governing skills, including the organization-wide sharing and Publishing settings you set here.
- What are projects?(opens in new tab): what a project is and holds, so you can decide how far it should share.
- Manage project visibility and sharing(opens in new tab): the project-sharing settings that live in Organization settings.
- Control project sharing for your organization(opens in new tab): what turning “Share projects” or “Public projects” off does, and how to set project sharing by role.
- Set organization instructions(opens in new tab): where the instructions live, who can set them, and the character limit.
- Claude Enterprise consumption guide(opens in new tab): the organization instructions section: the standing guidance every conversation carries.
- Scaling workflows with Claude at your organization(opens in new tab): what scaled sharing looks like in practice, from the Claude tutorial library.
Lesson activity
What to bring your governance owner and your security lead: the posture you chose, the reviewer for customizations before they spread organization-wide and for which groups, and whether code execution stays on and for whom. If the posture isn’t yours alone to set, this is the brief for them.
Before you record a posture, check it against three questions you can already answer:
- Which of the three postures matches how your company handles the tools its own people build today, and does any regulated group need a tighter posture than the rest?
- If your posture has a review gate, who is the reviewer, and for which groups?
- What should your organization instructions say: the two or three lines every conversation should carry about who you are and the standards Claude should follow?
→ Record this in the work-along companion, section Lesson 8.
Downloads
What’s next
Members can now build and share within the bounds you set. The next module, Spend, turns to what that activity costs: where spend caps sit across your organization, and who owns each one when a member reaches it.