Loading
In this lessonBy the end, you’ll be able to
  • Review how your five decisions relate to your rollout objective
  • Predict how a change to one setting cascades across the other decisions
  • Turn your completed companion into the rollout plan you walk your stakeholders through at kickoff

By now you should be well on your way to having concrete decisions for your Claude Enterprise deployment: they’ll either be made, or packaged and sitting with their owners. This lesson allows you to look at your decisions next to Pluto’s, consider what changing any one of them would set off, and reflect on how a regulated function’s answers hold together.

Your five answers

If you recall, Pluto’s objective from Lesson 1 was to have every business unit using Claude in its daily work by the end of the quarter, measured as weekly active usage in each unit, without a single security escalation from Payments & Trust. The column on the right (“Tie to the objective”) reads each of Pluto’s answers against this objective.

Open your companion and review your entry for each decision as you go down the table. The table mirrors the companion’s decision record with Pluto’s answers filled in for comparison.

DecisionPluto’s answerTie to the objective
1 · Structure & Identity
Lessons 4 and 5
• One organization
• Groups aligned with the org chart, plus a cross-unit Engineering group
• A dedicated payments-eng group
One organization keeps all five units in one rollout and one usage pool; the payments-eng group isolates the regulated function’s settings without a second organization.
2 · Access
Lessons 6 and 7
• Claude chat and Claude Cowork for every group
• Claude Code for Engineering and Platform first (payments-eng waited until visibility reporting was in place)
• Connectors scoped per group, read-only for payments-eng
Chat and Cowork everywhere puts Claude in every unit’s daily work; holding Claude Code and write-access connectors back for payments-eng protects the no-escalation constraint without significantly impacting adoption.
3 · Governance
Lesson 8
• Open build, reviewed spread for most groups
• Approve-first for Payments & Trust
Open building lets the four ordinary units spread what works; approve-first review keeps Payments & Trust’s customizations from becoming the escalation.
4 · Spend
Lessons 9 and 10
• Organization ceiling
• Group caps sized to typical usage
• Per-member overrides for the handful of Platform engineers running well above the group, after the first usage review
• A mid-range default model
• Monthly review of spend caps and requests
Spend caps sized to typical usage keep members working instead of paused, so adoption isn’t throttled; the monthly review moves the settings, not just the caps, when spend climbs.
5 · Visibility
Lessons 11 and 12
• Compliance API into the existing security review
• Telemetry to the observability stack
• Organization-wide retention set to the shorter window Payments & Trust requires
• Adoption read group by group
The record is on before members are in, so a Payments & Trust question gets evidence instead of an escalation; group-by-group reads show whether every unit is on track by quarter’s end.

Where your answer differs from Pluto’s, that’s your organization’s unique characteristics showing through: trace the difference back to the rollout objective you wrote in Lesson 1. If you find it challenging to explain the decision, it’s worth a second look before you share with your stakeholders.

Predict a cascade

Structure comes first, the other decisions attach their settings to the groups it defines, and Visibility reads across all of it. Now that you know what each setting is, the map has a second use: predicting what changes below a setting when you change it.

Add a group at Pluto, for instance, and it needs a surface grant (Lesson 6), a connector scope (Lesson 7), a cap (Lesson 9), and a dashboard filter (Lesson 12) before anyone in it goes live.

The interactive widget below runs one change through the decision map and shows what changes downstream, from where it starts to what it reaches.

Loading

Regulated functions: one posture, not five exceptions

If you have a regulated function, this section is the check that its five answers form one posture rather than five separate exceptions; Pluto’s Payments & Trust is the worked example.

  • Structure: its members sit in their own group, so the union rule gives them nothing broader than their own group’s role (Lesson 5).
  • Access: the same surfaces as their neighbors, with Claude Code held until visibility reporting is in place (Lesson 6), and connectors read-only (Lesson 7).
  • Governance: approve-first, while the rest of Pluto builds freely and shares within the group, with a reviewer for anything beyond it (Lesson 8).
  • Spend: a group cap sized like any other group’s, with every increase request getting a look before it’s approved (Lesson 9).
  • Visibility: they are the reason Pluto’s organization-wide retention window is the shorter one, with the Compliance API on and a named reader in the security review (Lesson 11).

Re-read those entries in your companion as a set. One group handled through the ordinary system, with no special machinery: that is why it holds. If your whole organization is regulated, that set is your baseline.

Set up resources

When a decision needs a second look before the kickoff, the article behind every setting in this course lives in one of these two collections.

Lesson activity

Three more steps turn your companion into the rollout plan you bring to your stakeholder kickoff.

  • Review the hard-to-undo settings: confirm each of the four (domain claiming, how many organizations, the group mapping, retention) on your companion’s Lesson 13 checklist is either decided, or on an owner’s desk with a decide-by date.
  • Close any open items: for each decision still open, write what is blocking it, what it takes to unblock, and a decide-by date. An owner’s name alone is not a plan; an open item with none of these is where a rollout stalls.
  • Sequence the plan: the companion lists the order (structure, then access, governance, spend, visibility on, then go-live by group); put an owner and a start date on each step.

→ Record this in the work-along companion, section Lesson 13.

Downloads

  • Work-along companion (Word)

    The editable Word version of the rollout plan you fill in lesson by lesson.

    Download
  • Work-along companion (PDF)

    The same rollout plan as a fillable PDF.

    Download

What’s next

The final lesson covers what happens when a new surface arrives: which of your answers carry over as they are, and which decisions you’ll run again.