This is still the fourth of the five decisions, Spend. You’ve set the three cap levels. Now you put them to use. Managing spend has three parts: how you’re billed, the settings that move spend before any cap is reached, and the review habit that tells you which to change. The aim is that a cap-increase request becomes a prompt to look, not an automatic yes.
How you’re billed
Under a typical Enterprise agreement, you pay a per-member platform fee plus pooled consumption measured in tokens. You can check your contract for your company’s source of truth. Tokens(opens in new tab) are the small chunks of text that Claude counts as it reads your input and writes its response. Longer prompts and longer conversations tend to cost more, and surfaces vary; agentic surfaces (Cowork and Claude Code, where Claude takes many steps on its own) do more behind the scenes than a single chat exchange, so they tend to consume more per task. If your contract is sales-assisted, that consumption bills monthly in arrears; if you’re on self-serve Enterprise, you prepay credits and usage pauses when they run out. See the help center to learn more about how Enterprise plans are billed(opens in new tab) or Claude Academy to learn more about tokens and embeddings(opens in new tab).
What matters for this lesson: consumption, not just headcount, drives the bill, and the pool is organization-wide, so one group’s heavy month draws from everyone’s pool. Whether a group can actually run the pool down is up to the caps you set (Lesson 9): none are mandatory, and any level left uncapped is simply unlimited.
The settings that move spend
Spend caps set ceilings; these settings decide how fast your groups approach them.
- The model default and the effort level: Lesson 6 covered where these settings live; the spend consequence matters here. Most members never touch the picker, so if that default is the most capable model at a high effort level, it’s your most expensive configuration and the one most of your usage will run on. Setting a mid-range model as the default (organization-wide, or per role, as Lesson 6 set up) and capping the effort level a role can use for its routine work moves more spend than most cap changes.
- Organization instructions as guidance at the point of use: your organization instructions reach members inside the conversation, at the moment cost is incurred, rather than in a document they’d have to find. A few instructions that can help with consumption: keep answers to the short version unless the member asks for more; work from the files the task needs rather than everything attached; reserve the highest effort for work that needs it. This is soft steering that can shape Claude’s output, not a hard limit.
- Customizations as a reuse lever: a skill loads only when a task calls for it, which is less token-intensive than re-sharing the prompt every time, and more consistent. Projects offer something similar: their instructions and files persist for everyone the project is shared with, though that context is present in each project conversation rather than loaded on demand.
- Member agentic usage habits: with agentic work, a task started and left running keeps drawing from the pool even if its owner no longer manages the task. In Cowork, for example, scheduled tasks keep consuming on their cadence whether or not anyone is watching. There’s no dedicated admin control for this today. The fix is a member habit: scope the task, point it at the files that matter, and regularly review your scheduled tasks and delete the ones you no longer need — the same way you’d stop compiling a recurring report nobody reads.
Reviewing before you raise
Three habits keep spend managed instead of merely capped.
- Question every increase: before you approve a request, ensure that the extra spend is justified rather than a symptom.
- Question every repeat, too: a repeated raise on the same group’s cap can mean usage is growing, or it can mean the cap was set below what members actually need, which blocks real work rather than reducing underlying spend. The review’s job is to ask which is happening: adjust the settings when usage is the symptom and re-base the cap when the cap is.
- Review the caps on a cadence, in both directions: which members and groups are reaching their caps, and which are underutilizing, so you can pre-empt requests instead of reacting to them and make adjustments that better balance spend across the organization.
Reading your spend
Three surfaces answer three kinds of questions, so use the one that fits.
| Surface | What it answers | Use it for |
|---|---|---|
| The analytics dashboard | Adoption and spend trends: spend by model, top consumers, where usage is climbing | Your regular review |
| Analytics chat | Ad-hoc questions in plain language (“who spent the most this month, and on which model?”) | A one-off question that doesn’t need a report |
| The Analytics API | The same usage and cost data, pulled programmatically into your own finance tooling | Reconciliation and chargeback; a Primary Owner generates the key |
For a group-by-group read, the Analytics API breaks usage and cost down by group, and the dashboard’s Skills view filters by group; the spend CSV is per member, so join it to your group mapping for a group view of anything else. One scope note so you reach for the right tool when automating: the Analytics API reads usage, while the Spend Limits API (Lesson 9) sets per-member caps.
Pluto’s spend governance
Pluto set a mid-range model as the organization default and reviews the dashboard monthly. In month two, Platform hit its cap and an increase request landed; the review showed most of that spend was the most capable model running routine pull-request summaries, so Pluto lowered the default model on the Engineering role that Platform’s members hold and left the cap where it was. The next month, Platform ran under its cap with the same volume of work.
The interactive widget below plays Pluto’s month two forward: you choose the setting Pluto changes (raise the cap, change the default, or set an effort cap) and watch the next month’s spend and the cap respond.
1 · Your decision
What is your spend-governance posture: where the defaults sit, how often you review, and what happens before a cap moves?
2 · The choices you can make
This decision is a judgment call, not a list of options. Two calls make it: how often you review, and whether any group’s spend needs its own review on top.
- How often you review: start monthly, because once the defaults are set, spend moves slowly, and a monthly pass over the analytics dashboard is enough to catch a trend while you still have levers to pull. Tighten to weekly or biweekly while the picture is still forming (e.g., during the first months of a rollout, a new surface or group coming online, a budget with no headroom, etc.) and stretch back out when the need for changes begins to plateau.
- Whether a regulated group needs its own review: a regulated group whose spend needs separate oversight should have its own review and its own owners, on top of whichever cadence the rest of the organization runs.
3 · If you change this later
The default model, the effort caps, and the review cadence are all settings you adjust as data comes in; each change applies from that point.
Set up resources
When you’ve made the call, the default and effort caps live in your organization settings, the organization instructions live where you set them in Lesson 8, and the review runs off the analytics dashboard.
- Claude Enterprise consumption guide(opens in new tab): how usage is metered, plus Analytics chat, the Analytics API, and organization instructions: the reading behind every spend review.
- How am I billed for my Enterprise plan?(opens in new tab): how the bill is calculated, so a raise or a cut lands where you expect.
- Manage model access for your organization(opens in new tab): per-role model access and effort caps, the lever behind the model-mix habit.
- Manage usage credits for Team and seat-based Enterprise plans(opens in new tab): buying, tracking, and topping up the credit pool.
Lesson activity
Write down your organization-wide default model, plus the default model and effort cap for any custom role that needs a different one, then set your organization-wide review cadence, put the first review on the calendar, and note the first three checks you’ll run when an increase request comes in. Draft the three lines you’ll add to your organization instructions, and write the member guidance, in your own voice, as the note you’ll send at rollout.
What to bring your budget owner: the defaults you’re proposing, the review cadence and who runs it, and the rule you’ll apply before approving any increase.
→ Record this in the work-along companion, section Lesson 10.
Downloads
What’s next
The next module, Visibility, covers what you can measure and how long conversation data is kept: the record you produce when someone asks what happened.