You’ve named the owners and stakeholders for each decision. Before you actually make the first one, you’ll cover three areas of groundwork, taking each in turn:
- Where you’ll be working: the three places you’ll administer Claude Enterprise.
- Who can do what: the roles that gate every action in your organization settings.
- The prerequisite check: six items to confirm before you choose a group structure, including domain claiming.
Your identity team may already have much of this in place for other systems. Your task here is to know what still needs to be in place and who owns getting it there.
Where you’ll be working
You administer Claude Enterprise from three places. Knowing which holds what keeps you from fruitlessly hunting for settings. A fourth, Claude Code’s managed settings, belongs to your platform lead (Lesson 6).
- Organization settings: most of the controls in this course — groups and roles, connectors, governance, spend, and visibility. You go here to change what a group is allowed to do.
- Your identity provider (IdP), such as Okta, Microsoft Entra ID, or equivalent: group definitions and membership, which Claude reads through the identity sync. You go here to change who is in a group.
- Claude Console: API keys and developer access, run as a separate organization with its own admin model. You go here to manage API access, which the settings above don’t govern.
A common mix-up is between the first two: if your groups sync, you change membership in your identity provider and permissions in Organization settings.
Who can do what
Every member holds a role, one of the four built-in roles (Primary Owner, Owner, Admin, User) or a custom role you define, and every action in your organization settings is gated by them. The exact capabilities that sit with each built-in role shift as the product evolves. See the Roles and permissions(opens in new tab) article for the current capability matrix. Lesson 5 covers the full role picture of User, Admin, and custom roles as part of the group design. The admin side matters now, because it determines who can actually enact the decisions this course walks through.
The prerequisite check
The first decision that you’ll make is Structure & Identity. This is the decision that requires the most work to change later, so you want to make sure you’re adequately prepared for it. There are six prerequisites you should have in place before you choose a group structure. Four are must-dos: three block group setup outright, and one is your insurance against locking yourself out. The other two can run in parallel.
| Prerequisite | Why it matters | Must-do before setup? |
|---|---|---|
| At least two members are assigned the Owner role directly, not through a group; if you use IdP role mappings, they are in the group mapped to Owner before you save it | Keeps a misconfigured group sync from locking your own team out of the settings that would fix it | Yes: your lockout insurance; do it before you configure single sign-on |
| The identity provider connection is configured and single sign-on is enforced | Claude reads groups from your IdP; no connection, no sync | Yes: blocks group setup |
| The provisioning app is set up in your identity provider | This is the IdP side of the sync; without it, groups don’t push | Yes: blocks group setup |
| Your domain is verified and claiming is on | Until claiming is on, members on your domain can sign up outside your organization, where none of your controls reach them | Yes: blocks group setup |
| You have a naming convention for the Claude groups you’ll create | Easy to agree on before groups exist; renaming later just needs a resync | No: can run in parallel |
| The billing owner is identified | Needed for the contract and for the spend decisions (Lessons 9 and 10) | No: not needed until the spend decisions |
A closer look at two prerequisites
Two of these prerequisites deserve a closer look than the table gives them — your lockout insurance and domain claiming.
Regarding lockout insurance, you should give at least two members the Owner role. Without IdP role mappings, assign them directly by name, so a group-sync error can’t take admin access away. With IdP role mappings, put those same people in the group mapped to Owner before you save the mapping. Once mappings are on, a direct assignment alone won’t restore your access; only the Primary Owner, who is never auto-removed, can.
The Primary Owner deserves special attention because it holds actions no other role can perform, and a couple of them come back later in the course. Give each admin the least-powerful role that covers their job, and keep the Primary Owner out of day-to-day admin duty. If the Primary Owner isn’t you, find out now who should hold this role.
The other prerequisite that deserves its own explanation: domain claiming. People at your company may have already been using Claude on a non-Enterprise account that they signed up for using a work email before your organization existed in Claude. Until you claim your domain, those accounts sit outside your organization, as does everything the members do in them. Verifying the domain proves you own it; claiming is the separate step that routes everyone signing in with that domain’s address into your organization. Once implemented, every future sign-up on the domain lands inside your controls. The help center’s domain-claiming(opens in new tab) and account-migration(opens in new tab) articles carry the exact steps.
Domain claiming comes last among the four must-do prerequisites for a reason: turning it on requires the groundwork before it so that everyone on the domain has a way to sign in once their account moves:
- Your domain is verified
- Organization creation on it is restricted
- Single sign-on is enforced (not just configured)
- Provisioning is live
A few callouts to note before you turn claiming on:
- It cannot be reversed.
- Members who already hold a personal account on your domain get a 30-day migration window, starting when you initiate the claim.
- Each of them chooses between bringing their existing conversations and projects into a new account in your organization, or starting fresh. Either way, custom skills don’t transfer in a personal-account migration, so they should export any they want to keep before migrating. Connected-app authorizations are revoked, so each app is reconnected from the new organization account, and any custom connectors re-added there, subject to your organization’s policy. Skills are potentially recoverable, though: a whole-organization Team-to-Enterprise migration retains members’ skills, which reappear once an admin re-enables them. Anyone who hasn’t chosen when the window closes gets a fresh account by default.
- The original personal account is deactivated in every case.
Your role here is to make this transition as smooth as possible: forewarn those members before you initiate, so nobody discovers the change only after their old account is gone. Consider sharing the following:
| Message | What to say |
|---|---|
| What’s happening | On [date] we’re bringing accounts on the [company] email domain into the company’s Claude organization. From that date you have a 30-day window to move your account. |
| The choice to make | Bring your existing conversations and projects into your new organization account, or start fresh. Either way, custom skills and connected apps won’t carry over, so save anything you rely on first. |
| The details of the transition | When the 30-day window closes you get a fresh account by default, and your current personal account is deactivated. |
| What to expect | A reminder with your deadline arrives by email and in the product. |
| Questions | Contact [admin or help channel] for any questions. |
Pluto’s prerequisites
As Pluto’s deployment team worked through the prerequisites, domain claiming was their one real hurdle: about forty members, mostly engineers, were already using Claude on Pluto’s email domain — the IT lead sent the notice above two weeks before initiating the claim — and every one of them came under Pluto’s control once claiming was on. The identity team connected single sign-on in the first week, the admin roles sit with the IT lead, and the Primary Owner role stays with the CIO, deliberately out of daily use. The identity team also stood up the provisioning app. Two directly assigned Owners and the group naming convention sit with the IT lead, and the billing owner is the CFO’s delegate.
Set up resources
These articles cover the groundwork above: SSO, provisioning, the roles matrix, and domain claiming, including what your members with personal accounts will see.
- Claim and migrate accounts on your domain(opens in new tab): the steps to verify and claim your domain.
- Respond to an Enterprise domain claim on your Claude account(opens in new tab): what your members with personal accounts see, so you can forewarn them.
- Move your personal Claude account to a Team or Enterprise organization(opens in new tab): what happens to a member’s skills, connected apps, and history when they migrate.
- Migrate your organization from Team to Enterprise(opens in new tab): how a whole-organization migration keeps members’ skills.
- Roles and permissions(opens in new tab): the current capability matrix for each built-in role.
- Set up single sign-on (SSO)(opens in new tab): configuring SSO, the setup you must enforce, not just configure, before you claim your domain.
- Set up JIT or SCIM provisioning(opens in new tab): the provisioning that has to be live so everyone on your domain has a way in.
Lesson activity
The interactive widget below tracks the six prerequisites: mark each in place or not yet, and copy the result into your companion.
Run down the six prerequisites and, for each, answer two questions: What is its current status, and who at your company owns getting it done? Any hard block that isn’t in place, and any prerequisite with no owner, must be resolved before you begin deciding settings.
→ Record this in the work-along companion, section Lesson 3.
Downloads
What’s next
In the next module, you will decide how many Claude Enterprise organizations you run, and design your groups.