Loading
In this lessonBy the end, you’ll be able to
  • Describe the three spend cap levels and predict which one applies to a given member
  • Explain what a member experiences at a cap and how their request reaches an Owner
  • Decide where caps sit for your organization and who owns the escalation

This is the fourth of the five decisions, Spend. You’ve set the rules for what members build. This lesson covers spend caps: the three levels they sit at, what happens when a member hits one, and who owns the escalation.

What caps are and where they sit

Spend caps come in three levels, from widest to narrowest:

  1. The organization ceiling: the total your organization can draw in a given month; no group cap or per-member override lets anyone draw beyond it.
  2. Group caps: per-member limits that every member of a group inherits, sized to that group’s typical usage.
  3. Per-member overrides: a specific member’s own limit, set individually, above or below their group’s number.

Under the group caps sits a seat default limit, set under Spending defaults — the number a member gets before setting any group cap or override. When a member belongs to two groups that both carry a cap, one organization-wide setting (Multi-group spend limit, under Spending defaults) decides which applies, and you choose whether the higher or the lower group cap wins. Set it deliberately, because unlike the permissions union rule from Lesson 5, where the broader grant always wins, here the decision is yours.

How caps work in practice

When a member hits their cap, their usage is paused. A pause is not an outage, and no work is queued to run later. The member can’t use Claude beyond the cap until their limit resets with the new month, or until an approved request lifts it. The member also sees an in-app prompt to request more, and the request routes to your Admins and Owners to approve or deny.

One thing to watch for at scale: approvals sit with your Owners, but the budget usually sits with someone else. This dynamic means that in-product requests can sometimes wait days for a decision. Large organizations commonly route cap increase requests through their own ticketing instead — the Spend Limits API can list, approve, and deny requests as well as set limits.

Rather than setting caps one member at a time, use the group cap as your scale mechanism: size it to the group’s typical usage and let membership do the assignment. A group cap is not a pooled budget the group shares, and it is not necessarily proportional to headcount — it answers “how much does one member of this group typically need?” Overrides are for specific exceptions, such as the analyst who runs a heavy monthly data analysis job with Claude Code. This gives the analyst what they need without raising the cap for the entire group that contains them.

Where per-member overrides multiply, the Spend Limits API, part of the Claude Enterprise Admin API (in public beta), sets them programmatically, so a platform team doesn’t have to set each one by hand. Group caps stay in your organization settings. If the list of overrides keeps growing, treat that as a signal that those members need a group of their own, not a longer exception list.

Pluto’s caps

Pluto set an organization ceiling from the budget owner’s number and group caps sized to each unit’s typical member. After the first month’s usage review, the handful of Platform engineers whose Claude Code work ran well above the group’s typical usage got per-member overrides rather than a higher Platform cap. Raising the group cap would have lifted the ceiling for every engineer, including the ones already well within it, so the overrides target just the outliers who need the extra room. Payments & Trust reviews every request that touches its group.

The interactive widget below shows how a group cap and a per-member override combine for one member, and which cap your Multi-group spend limit setting applies when she belongs to two groups.

Loading

1 · Your decision

Where do caps sit for your organization (the ceiling, the group caps, any day-one overrides), and who owns the escalation when a member hits one?

2 · The choices you can make

This decision is a judgment call, not a toggle. You have to make the call on both how you set your caps and who owns the escalation once they’re set. Weigh the considerations under each together.

You can lean on the Claude Enterprise consumption guide’s tier structure rather than inventing your own. It recommends defining consumption tiers by role type before rollout (light, standard, and power) so caps are assigned and adjusted consistently; chat is the lighter surface, and Claude Code and Cowork consume more per session.

Put a number on each tier from your own usage history or your account team’s sizing guidance if you have one, record the date you set it, and treat it as the opening number you adjust against your own usage rather than a target. Two things bound the number you land on: the organization ceiling your budget owner holds, and the surfaces each group actually gets from Lesson 6.

Setting a cap comes down to three considerations, plus one constraint if you prepay, each weighed against how much usage history you have and the shape of the group’s work:

  1. Sized to typical usage: the typical fit. Group caps sized to each group’s typical member, with membership doing the assignment.
  2. Tight, raised on evidence: when usage is genuinely unknown (no history, new surfaces), start tight and treat each request as the usage evidence you need to rightsize the budget. Raising on evidence means re-basing a group’s cap to observed usage once the first month backs it up, rather than approving small increments repeatedly.
  3. Planned room for spiky work: a group with month-end analyses or seasonal load gets a higher cap or overrides you set for the spike and remove afterward, instead of repeated emergency approvals.
  4. If you prepay usage credits: the ceiling is your remaining prepaid credit. At zero, usage pauses organization-wide until credits are added, so the budget owner is on every ceiling change.

Decide the escalation split when you set the caps, not after the first request lands. Name the Owner who approves routine requests and agree on the approval range with the budget owner up front; anything that would move a group cap or the ceiling is the budget owner’s call, with your usage story attached. Members knowing the loop exists matters more than the exact split.

3 · If you change this later

Caps can be changed freely; each change applies from that point.

Set up resources

When you’ve made the call, you’ll set the ceiling, group caps, and any overrides in your organization settings.

Lesson activity

In many organizations the budget owner commits these numbers; if that’s your case, the companion section doubles as the brief you hand the budget owner. In your companion, draft:

  • The cap table: the ceiling, the per-group numbers, and the tier you picked for each group, with why that tier.
  • The members, if any, you already expect will need overrides.
  • The escalation split: what you approve same-day, what goes to the budget owner.
  • Which cap wins when a member is in two capped groups.
  • Your organization’s usage history (if available), shared alongside the table so the reasoning behind each cap arrives with the ask.

What to bring your budget owner: the cap table, the overrides you expect, the escalation split, and the usage history behind them.

→ Record this in the work-along companion, section Lesson 9.

Downloads

  • Work-along companion (Word)

    The editable Word version of the rollout plan you fill in lesson by lesson.

    Download
  • Work-along companion (PDF)

    The same rollout plan as a fillable PDF.

    Download

What’s next

The next lesson covers how you’re billed and the settings that move spend without touching a single cap, so that when a request lands, raising the number is your last option instead of your first.