This is the second of the five decisions, Access. You’ve created your groups. Now you grant them access to different Claude surfaces. A surface is a place your members use Claude, and your Claude Enterprise contract can include several (e.g., Claude chat, Claude Cowork, Claude Code, Claude for Microsoft 365).
Under most Claude Enterprise contracts, every surface the contract covers is available for your organization to switch on. Who can then use it depends on their role: members on the built-in roles get every surface that is on; a Custom-role member gets a surface only when you grant it. The work is deciding who gets which, and when, so that a surface reaches a group when your rollout strategy calls for it, rather than switching everything on at once. Two mechanics come before that decision: how a grant reaches a group, and the models these surfaces run on.
How access is granted
Two layers decide whether a group can use a surface, and both must allow it.
- The organization-wide toggle is the ceiling: each surface has an on/off switch for the whole organization. Off means nobody has it, regardless of what their role allows.
- The role grant decides who has access under that ceiling: once a surface is on organization-wide, you grant it to the roles attached to the groups that should have it. Attach the surface to a group’s role, and every Custom-role member of the group gets it (Lesson 5); leave it off the role, and that group doesn’t gain access to the surface.
The interactive widget below shows the chain end to end: members land in a group, and the role applied to the group is what turns their access on.
Claude Code takes the same grant as any other surface: on for the organization, then attached to the roles of the groups that use it. Because it runs inside your engineering environment, it also carries a boundary configuration the other surfaces don’t have.
Those boundaries live in Claude Code’s managed settings, usually written by the platform or engineering lead who knows each team’s repositories, not by you. So when you grant Claude Code to a group, you decide which groups get it, and your platform lead configures which files, commands, and network destinations it can reach for each. Those managed settings can also pin Claude Code’s default model, though the models available to it stay governed on the Models page in your organization settings.
Models: what a group’s conversations run on
Every new conversation starts on a default model, on every surface that supports it, and you control that default. Out of the box it adheres to Anthropic’s default, which updates as models are released and retired. Where your chosen model isn’t available in a product, that product falls back to the recommendation.
To set the default yourself, choose an organization default:
- It holds through model releases until you change it. An Owner, Primary Owner, or a custom role with the Identity & Access permission can set it.
- Members can still switch models in their own conversations. That choice carries to their next one until you change the organization default, which resets those selections.
- A custom role can carry its own default model, overriding the organization default for its members.
- Alongside a default model, for the organization or for a role, you can set a default effort level, and a beta setting starts every new conversation on those defaults.
You can also limit which models members can reach and how much effort they can pick. Effort is how much work the model puts into a response; higher effort costs more tokens. Both limits work at two levels. Organization-wide, you turn each model on or off for everyone and set an effort cap on each model that applies to every member; no custom role can allow more than that model’s cap. Per role, you can narrow further: give a custom role a subset of models and its members see only those in the picker (Haiku models are always available and can’t be turned off), and cap the highest effort level they can pick on each model. Role-level limits apply only to Custom roles (Lesson 5). You can find resources on choosing between models(opens in new tab) and model effort(opens in new tab) on Claude Academy.
There are two main reasons to update the model default or restrict models for your organization:
- Spend: Models use tokens differently, so they cost different amounts to run. The most capable model is usually the most expensive place for routine work to happen. The help center’s article on how usage and length limits work(opens in new tab) covers how those limits differ by plan and model. Because most members run the model they see when they start a new task, the default steers most of your spend, and a model restriction caps what a group can spend per interaction. Lesson 10 goes into more detail on both as spend levers.
- Task fit: Coding teams, for example, may get more out of the most capable model as their starting point, while a team doing routine drafting may not need that level of capability. The default is set by role, so each group starts on the model that fits its work, and a restriction keeps a costly model out of the picker for a group that won’t gain significant benefit from it.
Pluto’s surfaces
Pluto gives Claude chat and Claude Cowork to every group, because its objective is broad daily use. Claude Code goes to Engineering and Platform, whose daily work is writing code. Payments-eng waits for Claude Code until Pluto’s visibility reporting is in place, which keeps Pluto’s constraint — no security escalation from Payments & Trust — intact. The remaining surfaces phase in group by group as the work calls for them.
The interactive widget below fills Pluto’s grid step by step (broad surfaces first, then the specialized ones) and stops at the one grant that can’t turn on yet, with the reason.
1 · Your decision
Which surfaces does each group get, and when do you phase them in?
2 · The choices you can make
This decision is a judgment call rather than a mechanical rule. There are two main considerations:
- Whether the surface changes the group’s daily work: grant on what the group needs and will use, not on what your contract happens to cover.
- Whether your rollout objective calls for holding a surface back: piloting Claude with one team before giving members access, or waiting on a review before a group gets a surface.
| The choice | When you’d choose it | What it means and the impact it has |
|---|---|---|
| Broad first, specialized where needed | Your rollout objective doesn’t call for holding a surface back, and only some groups’ daily work calls for the specialized surfaces. | Grant every group the general-purpose surfaces, which are where most members get their first value; holding specialized ones back keeps you from configuring boundaries for groups that would never use them. |
| Pilot, then widen | Your rollout objective calls for testing Claude with one team before giving members access. | Grant the surfaces to the pilot group alone and widen from there. What you learn from the pilot shapes the broad rollout; the other groups wait until your objective says widen. |
| Phased in behind a review | A constraint (the second half of your rollout objective) means a group must wait for a surface until a review clears. | The grant simply phases in after the review clears; the group gets the surface then — the constraint stays intact while the group waits. |
3 · If you change this later
Granting a surface later is cheap: it’s a role setting you can add any time. The expensive direction is taking one away: a group that has built its workflows on a surface loses a tool it relies on, mid-work, and revoking it is a change you’ll have to manage with those members.
Set up resources
When you’ve made the call, you’ll grant each surface through your organization’s roles. For any group getting Claude Code, loop in your platform lead at the same time, so the boundary configuration is ready when access is.
- Set up role-based permissions on Enterprise plans(opens in new tab): granting a surface to a group through its role.
- Manage model access for your organization(opens in new tab): organization-wide model access and effort caps, the per-role version of each, and which products those settings cover.
- Set a default model for your organization(opens in new tab): the organization default model and default effort level, per-role default models, and how the same default can resolve to different models by surface.
- Choosing between models(opens in new tab): guidance on model selection, from Claude Academy.
- Model effort(opens in new tab): guidance on effort levels, from Claude Academy.
- How usage and length limits work(opens in new tab): how limits differ by plan and model.
- Claude Code managed settings(opens in new tab): the boundary configuration your platform lead owns.
Lesson activity
For each of your groups, mark the surfaces it gets on day one and the ones you’ll phase in later, and why. List separately every group getting Claude Code: that grant travels with a boundary-configuration task for your platform lead.
What to bring your platform lead and budget owner: for your platform lead, the list of groups getting Claude Code and what each group’s code touches; for the budget owner, a heads-up if you’re setting per-role default models, since that’s where the spend settings (Lesson 10) begin.
→ Record this in the work-along companion, section Lesson 6.
Downloads
What’s next
Your groups can reach their surfaces. The next question is what Claude can reach on their behalf: the connectors that let it read from and act on your organization’s tools. The next lesson covers the three gates that decide whether a connector works for a member, and the one control worth deciding tool by tool: read-only or read-write.