This is the fifth of the five decisions, Visibility. You’ve set what your rollout costs. This lesson covers visibility: the three pieces (the Compliance API, OpenTelemetry, and retention) and the one decision among them that’s hard to walk back.
What visibility is for
The first four decisions you made configure what Claude does. Visibility is how you determine whether they’re working. Visibility also lets you answer specific after-the-fact questions with evidence: Which members touched a particular account? What did Claude produce in a sensitive conversation? How long is that conversation kept? These answers can only come from records you were already keeping.
That’s why you set visibility up before members get access, not after: the stretch between first access and the day you turn recording on is time with no content record behind it. Three pieces give you the coverage: the Compliance API (conversation content, plus audit log events), OpenTelemetry (how the surfaces are running), and retention (how long content is kept).
The Compliance API: your record of conversation content
The Compliance API is the content-carrying record. It is generally available for Claude chat on Enterprise plans, excluding Public Sector organizations, and for Claude Platform customers. Coverage extends to Cowork — through Claude, Claude Desktop, and Claude Mobile — and to Claude Code through the CLI and Claude Desktop, generally available for Enterprise customers; both run on your organization’s existing Compliance Access Key and settings, so there is nothing extra to integrate. The help center’s Compliance API article(opens in new tab) links the setup documentation on Claude Platform Docs. It carries activity feed events, chat data, and file content, so it can answer “what was said” and “what was shared,” not just “who logged in when.” Whether it meets a specific legal or regulatory requirement is your legal and compliance owners’ call. Integrate it with the CASB, DLP, eDiscovery, and SIEM tools you already run — many of those vendors have built integrations on the Compliance API, listed in Get started with Claude Compliance API integrations(opens in new tab).
The Compliance API is easy to confuse with two other records:
- Audit logs are metadata-only. They record events (who did what when: admin and member actions) with no prompts and no completions. The Compliance API now includes audit log events too, so one record carries both, but the distinction still matters: when someone asks for content, metadata alone is the wrong answer.
- Full data exports are a separate Primary Owner capability, for pulling your organization’s data wholesale rather than reviewing it case by case.
The Primary Owner enables the Compliance API. Access keys are scoped when they’re created: a Primary Owner key can cover every organization under the parent, while an Owner key covers that Owner’s organization only. A Primary Owner can also create a key scoped to a single organization (a child of the parent), not only a parent-wide one — scope is a per-key choice at creation, not fixed by role. The decision that matters after that is who reads it: a record no one reviews isn’t actually a control. Many companies already have a place where security logs go (a SIEM or your security tooling’s central collection point) with an owner who reviews them. Route the Compliance API there, and Claude becomes one more source in a review process that already exists.
OpenTelemetry: how the surfaces are running
OpenTelemetry export sends operational telemetry to your observability stack: usage patterns and performance, and on some surfaces conversation content. Claude Code has a documented opt-in for logging prompts if your engineering team turns it on; by default its telemetry is operational data. Cowork’s export includes prompt content by default, so filter it in your collector if your policy requires. Treat OpenTelemetry as “how it’s running,” complementary to the Compliance API’s “what was said,” and optional: the Compliance API, not telemetry, is the record to rely on for content. If your platform team already runs an observability stack, this is a routing task for them.
Retention: how long content is kept
Retention is how long conversation content is kept before deletion. Left at the default, content is kept indefinitely until you or your members delete it. If you set a custom retention window instead, content is deleted automatically on your schedule: the clock runs from a chat’s last message and from a project’s last update, and for a chat kept inside a project, the project’s window applies instead of the chat’s. The shortest custom window is 30 days. This setting has no zero-retention option.
Data reached through the Compliance API follows its own retention model:
- Activity feed and remote session transcripts (sessions run on Anthropic’s servers, not on a member’s machine): six years regardless of the window you set.
- Local session transcripts from Cowork and Claude Code: your custom window when you set a finite one, or six years when you don’t.
So a short window limits what members keep, not what the compliance record holds.
Retention is an organization-wide setting, so choose it against the data-governance policy your company already has for this class of content, and involve whoever owns that policy, so the number is approved before you set it. If a regulated function needs a shorter window than the rest of your organization would like, the shorter window is what everyone gets, so name that trade-off to the affected teams so they’re aware.
One proposal to bring to that conversation is inference hooks: every prompt from Claude chat, Cowork, and Claude Code goes to a server your security team or their vendor operates for an allow-or-deny decision before Claude answers, so content that shouldn’t reach Claude at all is blocked at the door rather than governed by retention after the fact. The help center’s Inference hooks overview(opens in new tab) covers what they are and who can turn them on.
The interactive widget below shows how each of these decisions affects your ability to answer questions about your data after the fact.
Pluto’s visibility
Pluto’s Primary Owner enabled the Compliance API before general rollout and routed it into the security review Pluto already runs, so a named reviewer reads it as part of an existing process. Cowork and Claude Code sessions fall under the Compliance API’s coverage, and their operational telemetry exports to the observability stack that Platform already runs. And because Payments & Trust required a shorter window than the other units would have chosen, the risk owner set the organization-wide retention to that shorter number.
1 · Your decision
What retention window do you set, and is the Compliance API on and routed to a reviewer?
2 · The choices you can make
| The choice | When you’d choose it | What it means and the impact it has |
|---|---|---|
| Match your existing data policy, Compliance API on | The default. You have a data-governance policy for this class of content and a security/compliance review process a named reviewer already runs. | Retention set to whatever your data-governance policy already says for this class of content. Compliance API on and routed to the review you already run. |
| Regulated posture, Compliance API expected | You handle regulated data. | Compliance API moves from optional to expected. The retention window is typically set organization-wide against your regulatory and contractual obligations rather than your general data policy — that call sits with your risk owner. The whole organization gets the regulated group’s number. |
| Compliance API off, condition documented | No review process exists and none is planned. | Leave the Compliance API off for now and write down the condition that turns it on. Note that until it’s on, questions about that period have no content record to draw on. |
If part of your company’s data must be fully separated from the rest, that isn’t a retention setting: it’s the separate-organization question from Lesson 4, so route it back there rather than trying to solve it here.
3 · If you change this later
The Compliance API and OpenTelemetry are toggles and destinations you can change any time. Retention is different in kind: the setting moves freely, but the content it deletes doesn’t come back. Shortening the window later erases history your members had built up under the old one. So agree on the window once, before members accumulate work under a number you’ll want to change.
Set up resources
When you’ve made the call, retention and the Compliance API are set in Organization settings, and the Primary Owner turns the Compliance API on.
- Configure custom data retention controls for Enterprise plans(opens in new tab): setting your organization-wide retention window.
- Access the Compliance API(opens in new tab): enabling the record and routing it into the review you already run.
- Access audit logs(opens in new tab): the record of admin and member actions, which you pull through the Compliance API alongside the conversation record.
- View usage analytics for Team and Enterprise plans(opens in new tab): the adoption read (Lesson 12).
- Monitor Claude Cowork activity with OpenTelemetry(opens in new tab): Cowork’s export, which includes prompt content by default.
- Monitoring(opens in new tab): enabling and configuring OpenTelemetry export for Claude Code.
- Inference hooks overview(opens in new tab): proposing a pre-answer allow-or-deny gate for content that shouldn’t reach Claude at all.
- Get started with Claude Compliance API integrations(opens in new tab): the CASB, DLP, eDiscovery, and SIEM integrations vendors have built on the Compliance API.
Lesson activity
This is one of the two decisions that usually escalates, so the companion section doubles as the brief you hand the visibility owner from Lesson 2. The risk lead makes the call for this one. Assemble it in four parts:
- The three pieces (conversation content, operational telemetry, retention), the process at your company it plugs into, and the person who owns that process. Any piece with no existing process is one where you’d be building a review process from scratch. Flag it before rollout, because those take the longest to stand up.
- Your recommended retention window and the existing policy it matches.
- Your Compliance API recommendation, with the name of whoever would read it.
- Where telemetry lands.
What to bring your visibility owner: the three pieces, your retention recommendation, your Compliance API recommendation and who would read it, and where telemetry lands. Hand it to the visibility owner you named in Lesson 2, and record their call when it comes back.
→ Record this in the work-along companion, section Lesson 11.
Downloads
What’s next
You can now prove what happened. Whether the rollout is working is a different question with a different answer: the adoption signals your analytics report, read against the rollout objective you set in Lesson 1. The next lesson shows you how to read them, where they can mislead you, and how to set the pace goal that gives your objective a timeline.